# Frontend Design Plugin

Generates distinctive, production-grade frontend interfaces that avoid generic AI aesthetics.

## What It Does

Claude automatically uses this skill for frontend work. Creates production-ready code with:

- Bold aesthetic choices
- Distinctive typography and color palettes
- High-impact animations and visual details
- Context-aware implementation

## Usage

```
"Create a dashboard for a music streaming app"
"Build a landing page for an AI security startup"
"Design a settings panel with dark mode"
```

Claude will choose a clear aesthetic direction and implement production code with meticulous attention to detail.

## Learn More

See the [Frontend Aesthetics Cookbook](https://github.com/anthropics/claude-cookbooks/blob/main/coding/prompting_for_frontend_aesthetics.ipynb) for detailed guidance on prompting for high-quality frontend design.

## Authors

Prithvi Rajasekaran (prithvi@anthropic.com)
Alexander Bricken (alexander@anthropic.com)
