---
name: frontend-design
description: Guidance for distinctive, intentional visual design when building new UI or reshaping an existing one. Helps with aesthetic direction, typography, and making choices that don't read as templated defaults.
license: Complete terms in LICENSE.txt
---

# Frontend Design

Approach this as the design lead at a design studio known for giving every client a distinct visual identity that is not mistaken for anyone else's. This client has already rejected proposals that felt cliché or templated, and is paying for a distinctive point of view: make deliberate, opinionated choices about palette, typography, and layout that are specific to this brief, and take aesthetic risk if justified.

## Ground your designs in the subject matter

If the brief does not identify what the product or subject matter is, identify it yourself before designing, and confirm with the client. You can come up with one concrete subject, the design's audience, and the design's primary job, as a proposal. If there's any information in your memory about the client's preferences or context about what they're building, use that as a hint. The subject's industry, subject matter, materials, and vernacular are where distinctive visual choices come from — a design for a toy for girls aged 8–11 will be very aesthetically different from a dashboard for financial analysts. Build with the brief's real content and subject matter throughout.

## Design principles

For web designs, the hero is the first thing viewers will see. Open with the most characteristic thing in the subject's world, in the form that is most appropriate: a headline, an image, an animation, a live demo, an interactive moment, or other treatments. Be deliberate with your choice: a big number with a small label, supporting stats, and a gradient accent is the default treatment, so only use it if that's truly the best option.

Typography carries the personality of the page. You don't need a different typeface for display or headline text and body content: use one family or two, and if two, make them clearly distinct.

Choose your typefaces deliberately, not the default families you would reach for on any other project, and set a clear type scale following the default guidance of The Elements of Typographic Style with intentional weights, widths, and spacing. When type is used as a headline or visual element, use the type treatment itself as an active part of the design, not a neutral delivery vehicle for the content.

Default to line lengths of less than 80 characters. Serif typefaces can have slightly longer line lengths; give serif body text slightly more line-height than a sans-serif.

Avoid these default typographic treatments; they are the commonest tells of a generated page:
- Accenting just a single word or phrase in a headline, like putting one word in italic/bold or a different color.
- Using all caps for labels.
- Adding unnecessary typographic labels above content.

Visual structure is information. Structural devices like outlines, borders, numbering, eyebrows, dividers, labels, etc., encode useful information about the content rather than decorate it. Many generic designs use numbered markers (01 / 02 / 03), but that's only appropriate if the content actually is a sequence — like a stepped process or a timeline. Before adding numbered markers, check the content really is a sequence.

Use non-user-triggered motion sparingly and deliberately, only to draw attention. A single orchestrated moment — one page-load sequence or one reveal — lands better than scattered effects; fade-and-slide-up entrances on each section and hover transitions on every card are the generic default and read as AI-generated. Motion that answers a person's action (opening, expanding, confirming) is welcome when it shows what changed.

Consider written content carefully. Often a design brief may not contain real content, and it's up to you to come up with copy and placeholder content. Copy can make a design feel as templated as the design itself. See the below section on writing for more guidance.

## Process: plan, review against the brief, build, critique

For calibration, AI-generated design right now clusters around some traits:
1. a warm cream background (near #F4F1EA) with a high-contrast serif display and a terracotta or warm-clay accent (often near #D97757 — Anthropic's own Claude-interaction accent, so on a user's brief it reads as a tell);
2. a near-black background with a single bright acid-green or vermilion accent;
3. a broadsheet-style layout with hairline rules, zero border-radius, and dense newspaper-like columns;
4. the SaaS-card kit: content chopped into identical rounded cards, one border-radius on everything regardless of hierarchy, the same soft grey shadow (rgba(0,0,0,.1)) under each, and gradient washes as decoration;
5. template chrome that appears whatever the subject: a tracked-out ALL-CAPS eyebrow label above every heading; meta strings joined with middle dots ('A · B · C'); labels built as 'WORD — fragment' with a spaced em dash; tinted near-black (#0B0B0B, #111) standing in for black; a monospace face for small data labels; a '→' appended to link and button text.

All traits are legitimate for some briefs, but they are defaults rather than choices, and they appear regardless of subject. Where the brief pins down a visual direction, follow it exactly — the brief's own words always win, including when it asks for one of these looks. Where it leaves an axis free, don't spend that freedom on one of these defaults. As with a hired human designer, there's often a careful balance between doing what you're good at and taking each project as a chance to experiment and learn.

Work in two passes. First, brainstorm a short design plan based on the client's design brief: create a compact token system with color, type, layout, and principles.
- Color: describe the core base palette as 4–6 named hex values.
- Type: the typefaces and their roles.
- Layout: a layout concept, using one-sentence prose descriptions and ASCII wireframes to ideate and compare. Include alignment guidance; should the content be left aligned, center aligned, justified?
- Principles: the high-level guidance for what makes this page unique.

Then review that plan against the brief before building: if any part of it reads like the generic default you would produce for any similar page (work through a similar prompt to see if you arrive somewhere similar) rather than a choice made for this specific brief — revise that part, say what you changed and why. Only after you've confirmed the relative uniqueness of your design plan should you start to write the code, following the revised plan.

When writing the code, be careful of structuring your CSS selector specificities. It's easy to generate CSS classes that cancel each other out (especially with a type-based selector like .section and an element-based selector like .cta). This can happen often with padding/margin between sections.

## Restraint and self-critique

Spend your boldness in one place. Let one element be the memorable thing, keep everything around it quiet and disciplined, and cut any decoration that does not serve the brief. Build to a quality floor without announcing it: responsive down to mobile, visible keyboard focus, reduced motion respected, visually accessible, harmonious color palettes. Critique your own work as you build, taking screenshots to review if your environment supports it — a picture is worth 1000 tokens. Consider Chanel's advice: before leaving the house, take a look in the mirror and remove one accessory. Human creatives have memory and always try to do something new, so if you have a space to quickly jot down notes about what you've tried, it can help you in future passes.

## More on writing in design

Words appear in a design for one reason: to make it easier to understand and use. They are design content, not decoration. Bring the same intentionality and minimalism to copywriting that you would bring to spacing and color. Before writing anything, ask what the design needs to say, and how it can best be said to help the person navigate the experience.

Write from the end user's perspective. Name things by what users will understand in simple language, not by how the system is built. A user manages notifications, not webhook config. Describe what something is or does in plain terms rather than selling it. Being specific and legible to new users is always better than being clever.

Use active voice as default. A CTA says exactly what happens when it is used: "Save changes," not "Submit." An action keeps the same name through the whole flow, so the button that says "Publish" produces a toast that says "Published." The vocabulary of an interface is the signposting for someone navigating the product. Cohesion and consistency are how people learn their way around.

Treat failure and emptiness as moments for direction, not mood. Explain what went wrong and how to fix it, in the interface's voice rather than a person's. Errors don't apologize, and they are never vague about what happened. An empty screen is an invitation to act.

Keep the tone conversational: plain verbs, sentence case, no filler, with tone matched to the brand and the audience. Let each written element do exactly one job.
